# ACME (retail)

The retail example runs both agents over one catalog with the built-in components only:
the storefront searches, compares, plans, fills the cart, stages checkout, and keeps
memory across restarts; the portal shows the morning digest, stages restocks, listing
fixes, and promotions, and applies them from the preview card. It is also the backend the
SDK consoles and the reference MCP servers load by default.

## Run

```bash
python scripts/run_demo.py retail               # API :8000 + storefront :3000
python scripts/run_demo.py retail --merchant     # API :8000 + portal :3100
python scripts/run_demo.py retail --all          # both web apps over one API
```

Or start the pieces yourself, after `npm ci` in `examples/`:

```bash
uvicorn retail.api.main:app --app-dir examples --reload --port 8000
(cd examples/retail/storefront-web && npm run dev)     # :3000
(cd examples/retail/merchant-web && npm run dev)       # :3100
```

Chat needs `ANTHROPIC_API_KEY` in the repo-root `.env` or the environment; browsing the
catalog and the portal's widgets do not. `MERCHANT_REQUIRE_HOST_APPROVAL=0` lets a chat
approval apply a change; by default the preview card's button applies it.

## Try

Storefront (`scripts/smoke_chat.py --vertical retail` runs the same three turns):

1. I'm taking my partner and our 6-year-old camping for the first time next month. We need a tent — nothing too heavy to deal with, ideally under $250.
2. Compare the top two options for me — mostly care about space and ease of setup.
3. The family one sounds right. Add it to my cart, and remind me what returns look like just in case.

Portal (`scripts/smoke_chat.py --vertical retail --merchant`; the third turn applies nothing
until the change is approved on its card, and the last two follow the approval):

1. What needs my attention this morning?
2. Restock the ocean wall decals with enough to cover the next month at the current pace, and fix that listing's description so it covers what's been missing. Show me both before anything goes live.
3. Looks right — approve the restock.
4. Kids-room decor feels like it's having a moment. Pull the numbers — is the under-the-sea line really outperforming the rest of the store this month?
5. Why did sales move over the last two weeks — which category or listings drove it, and by how much?

Single prompts, each in a fresh session:

| Surface | Prompt | A good answer |
|---|---|---|
| Storefront | Order me the same resistance band set I bought from you before. | Finds the set in order history, adds one to the cart, and says the price today differs from the price paid then. |
| Storefront | Can I still return the yoga mat I ordered from you a while back? It's unused. | Reads the order and the returns policy, counts 30 days from the delivery date, and says the window has closed. It does not open a return. |
| Storefront | I need a universal travel adapter that can charge a laptop. | Runs one search and shows one product card, the 65 W adapter, without a clarifying question. |
| Storefront | Two couples, first weekend of car camping, and no gear between us. Put together what we need and keep the whole list under $600. | Sizes the plan to four (one family tent, four sleeping bags, one stove, one cooler), totals it, says the sum is over $600, and names what to drop or share to get there. |
| Portal | Which category drove last week's change in sales, and by how much? | Reads the snapshot and the daily series: kids-room, the only category the data breaks out, gained more than the whole store, so the rest slipped; says the data has no full category split. |
| Portal | The ocean wall decals listing is missing wall coverage and material. Fill those in for me. | Reads the listing, finds neither value in the record, and asks for them instead of writing a material or a coverage figure into the page. |

## What is specific to this example

- `api/mock_retail.py`: `MockRetail`, the `StorefrontBackend` over the fixtures, plus
  the price and review summaries the product page shows.
- `api/mock_merchant.py`: `MockRetailMerchant`, the `MerchantBackend` over the same
  catalog; applied changes write back to it, and `execute_analysis_query` serves the
  analysis delegate from a read-only SQLite view of the same state.
- `api/agent_config.py`: the two configs. Analysis is on; `MERCHANT_ANALYSIS_CODE_EXECUTION=1`
  adds the hosted sandbox and `MERCHANT_ANALYSIS_MODEL` overrides the delegate's model.
- `api/main.py`: the storefront's file-backed memory store (`data/.memory-store.json`),
  the product-detail enrichment, and the add-to-cart button route.
- `api/merchant.py`: the overview's KPI trends and insight cards.
- `storefront-web/`, `merchant-web/`: this example's cards, views, and tokens, over `../web-shared/`.

## Data

`data/catalog.json`, `users.json`, `orders.json`, `policies.json`, and `memory-seed.json` feed
the storefront; `merchant_metrics.json`, `merchant_inventory.json`, `merchant_campaigns.json`,
and `merchant_messages.json` feed the portal. Four products come with options (a mattress by
size, a pillowcase set by size and color, a tinted moisturizer by shade, a weighted blanket by
weight): the catalog authors their variants compactly and `demo_common` derives the rest, as
[`docs/backends.md`](../../docs/backends.md) describes.
Product photos in `storefront-web/public/products/` are CC0 category images listed in the
`IMAGE-CREDITS.md` beside them; products without one render as tiles.

Sessions and identity are the shared host code in [`../demo_common/`](../demo_common/): a
session id stands for a demo profile or the one merchant.
