# Product image credits

Every image in this directory is dedicated to the public domain under [CC0 1.0](https://creativecommons.org/publicdomain/zero/1.0/)
(or is a public-domain work). Sources are listed for provenance; CC0 requires no attribution.
Images were curated so that no real brand, logo, or identifiable person appears, and they illustrate
the *category* of each fictional ACME product — they do not depict the fictional products themselves.
Products without an image here intentionally fall back to the storefront's built-in emoji tiles.

| File | Fictional product | Source | Creator | License |
|---|---|---|---|---|
| `AR-1002.webp` | ACME Signature 15-Bar Espresso Machine with Steam Wand | [flickr](https://www.flickr.com/photos/147875007@N03/32191471803) | Rawpixel Ltd | CC0 1.0 |
| `AR-1106.webp` | ACME Select 1080p Webcam with Auto-Framing | [rawpixel](https://www.rawpixel.com/image/5907091/photo-image-public-domain-technology-computer) | — | CC0 1.0 |
| `AR-1108.webp` | ACME Select LED Desk Lamp with Wireless Charger | [flickr](https://www.flickr.com/photos/135396164@N05/42381074432) | freestocks.org | CC0 1.0 |
| `AR-1401.webp` | ACME Playroom Stacking Wooden Block Set (54 pc) | [rawpixel](https://www.rawpixel.com/image/5949752/free-public-domain-cc0-photo) | — | CC0 1.0 |
| `AR-1407.webp` | ACME Playroom National Parks 1000-Piece Puzzle | [rawpixel](https://www.rawpixel.com/image/3337958/free-photo-image-puzzle-cc0-creative-commons) | — | CC0 1.0 |
| `AR-1501.webp` | ACME Paws Orthopedic Memory Foam Dog Bed, Large | [flickr](https://www.flickr.com/photos/36943025@N07/16795551505) | L's pets & stuff | CC0 1.0 |
| `AR-1508.webp` | ACME Paws 10-Gallon Aquarium Starter Kit | [flickr](https://www.flickr.com/photos/43296902@N00/103922316) | Dennis S. Hurd | CC0 1.0 |
| `AR-2104.webp` | ACME Makers 300-Piece Meadow Puzzle | [rawpixel](https://www.rawpixel.com/image/5924996/photo-image-public-domain-free-game) | — | CC0 1.0 |
| `AR-2108.webp` | ACME Playroom Solar System Poster Set (4 pc) | [rawpixel](https://www.rawpixel.com/image/7689067/map-the-solar-system) | libraryofcongress | Public domain (1880s print, Library of Congress) |
